Claude Science product overview
9 min readClaude Science is an AI daily driver that takes the toil out of science so researchers spend their time on the work only they can do. It's an agentic research app for the digital workflows core to scientific progress, from planning research and running analysis to explaining the results, all through natural language with Claude. It covers the six workflow archetypes that fill a biologist's day—literature review, experiment planning, data management, data analysis, figure generation, and scientific writing—and its starting thesis is to remove the toil between them: the database schemas, format conversions, and package interop that sit between a question and its answer, so the scientist keeps the design decisions and the interpretation.
The product is built first for computational and dry-lab biologists, and Anthropic's early-access program found that wet-lab scientists and PIs adopt it close behind—it extends their computational reach the same way Claude Code did for non-engineers. The starter catalog skews to biology, but the core extends to chemistry, neuroscience, and ML research.
How it works
Claude Science is a standalone application for macOS and Linux that runs a local daemon with its UI in the browser—the same model as a Jupyter notebook, but the agent is driving. The scientist installs it wherever the data lives: a laptop, a lab Linux box, an HPC login node, or a cloud VM. Data, compute environments, and agents stay on that machine, while the scientist connects from a laptop browser over an SSH tunnel when the daemon is running remotely. When a job needs bigger hardware, Claude Science dispatches it from the same session to the lab's own GPU box, SSH host, SLURM cluster (it auto-detects SLURM and writes the batch directives), or serverless GPU account.
Once installed, agents can be pointed at any local folder, including FASTQ files, AnnData objects, Seurat objects, and connect natively to S3, GCS, GitHub, and institutional literature access. Conda and pip environments are managed per specialist, and sessions, kernels, and artifacts persist across reboots.
Domain expertise, ready on day one
Claude Science ships with configurable capabilities for common scientific workflows, backed by optional connections to more than sixty scientific databases and roughly 150 curated skills. When a project spans domains, it plans and routes across them automatically. Public databases and other third-party resources are governed by their own licenses and use terms; organizations are responsible for ensuring their use — including commercial use — complies with those terms and their own entitlements. Information about network domains, connectors, and skills can be found in Settings.
Claude Science ships a library of pre-built Python skills that, if enabled, allow Claude to access certain major open scientific databases, so a scientist can ask a question in plain language and Claude writes and executes the query against the source of record, returning results with provenance.
Because these skills run code rather than retrieve documents, Claude can chain them: pull a gene's variants from one database, cross-reference drug interactions in another, and check expression across cell types in a third, inside a single analysis. Each skill is open source, so computational teams can inspect the query logic, pin versions, or extend a skill with their organization's own filters and output formats.
The table below groups them by the kind of question they answer.
Genes, variants, and annotation
| Skill | Source | Use when |
|---|---|---|
gene-database | NCBI Gene / Datasets | Looking up a gene by symbol or ID — RefSeqs, GO terms, genomic location, associated phenotypes, batch retrieval. |
biothings-database | BioThings.io (MyGene, MyVariant, MyChem, MyDisease) | Resolving identifiers across databases or pulling aggregated annotation for a gene, variant, compound, or disease in one call. |
ena-database | European Nucleotide Archive | Retrieving raw sequence data — FASTQ reads, assemblies, sample metadata — by accession. |
harmonizome-database | Harmonizome | Asking what a gene is associated with across 170+ functional genomics resources at once. |
Expression and single-cell
| Skill | Source | Use when |
|---|---|---|
cellxgene-census | CZ CELLxGENE Census | Filtering 125M+ cells by type, tissue, or disease and pulling expression matrices straight into scanpy or PyTorch. |
immgen-database | ImmGen | Checking expression of a gene across mouse immune cell populations. |
allen-brain-database | Allen Brain Atlas | Querying gene expression, connectivity, or spatial transcriptomics across mouse and human brain regions. |
Oncology
| Skill | Source | Use when |
|---|---|---|
cosmic-database | COSMIC | Searching somatic mutations, the Cancer Gene Census, mutational signatures, or fusion events. Requires institutional authentication. |
tcia-database | The Cancer Imaging Archive | Pulling DICOM imaging series from public cancer imaging collections for radiomics or model training. |
Pharmacology and safety
| Skill | Source | Use when |
|---|---|---|
clinpgx-database | ClinPGx (PharmGKB) | Checking gene–drug interactions, CPIC dosing guidelines, or allele function for a pharmacogenomic question. |
fda-database | openFDA | Searching adverse event reports, recalls, drug labels, device 510(k)/PMA records, or UNII identifiers. |
Metabolomics
| Skill | Source | Use when |
|---|---|---|
hmdb-database | Human Metabolome Database | Looking up any of 220K+ human metabolites — properties, biomarker associations, NMR/MS spectra, pathway membership. |
metabolomics-workbench-database | Metabolomics Workbench | Searching 4,200+ public metabolomics studies, RefMet nomenclature, or running m/z lookups. |
Neuroscience
| Skill | Source | Use when |
|---|---|---|
neuromorpho-database | NeuroMorpho.Org | Retrieving neuron morphology reconstructions and morphometrics by species, brain region, or cell type. |
openneuro-database | OpenNeuro | Finding and pulling BIDS-formatted MRI, fMRI, EEG, MEG, or PET datasets. |
Multi-database toolkits
For exploratory work that crosses several sources, Claude can also load broader Python toolkits as skills:
| Skill | Coverage | Use when |
|---|---|---|
bioservices | 40+ services — UniProt, ChEMBL, PubChem, Reactome, QuickGO, KEGG, Ensembl, BioMart, and more | Running pathway analysis or ID mapping across many providers through one unified interface. |
gget | 20+ databases — Ensembl, UniProt, NCBI, ARCHS4, Enrichr, OpenTargets, PDB, AlphaFold, BLAST | Quick one-liner lookups: gene info, enrichment, reference genome download, a fast BLAST. |
biopython (Bio.Entrez) | All NCBI Entrez databases — PubMed, Gene, Nucleotide, Protein, SRA, Taxonomy, Assembly, BioProject | Anything that lives behind NCBI E-utilities and isn't covered by a more specific skill above. |
hmmer | Pfam, UniProtKB, Reference Proteomes | Profile and sequence searches — phmmer, hmmscan, hmmsearch, jackhmmer — for domain identification and remote homology. |
foldseek | AlphaFold DB, PDB100, ESMAtlas, CATH | Searching by 3D structure rather than sequence to find structural homologs the sequence would miss. |
The catalog is opinionated but open: a lab can save any working pipeline as a reusable skill, build a custom specialist for its own methods from inside any session, or wrap an internal API once so every future session inherits it.
Analysis that holds up under review
Five design choices make Claude Science suitable for scientific work.
Persistent kernels
Agents load a dataset into a persistent Python or R kernel once; from then on they're exploring it, not re-loading it. Variables, dataframes, and loaded models stay in memory across the whole analysis. Agents see their own plots—every figure generated is fed back into the agent's context, so it runs QC on its own output, spots the outlier cluster in its own UMAP, and filters it before moving on.
Full provenance on every artifact
Figures, tables, reports, and notebooks are first-class objects, not files to dig up afterward. Each ships with four layers of history: a human-readable description of what was done, the exact reproducible code that produced it, the conversation itself and the reasoning that led there, and a snapshot of every package and version used.
A background reviewer
A separate reviewer agent reads each session's transcript while the primary agent works and flags any claim it cannot trace to evidence. Findings surface inline at the suspect sentence and the agent fixes them before finishing. The reviewer runs every session by default and can be triggered manually at any point.
Plans before actions, permissions you can see
Claude Science drafts each task as a step-by-step plan and waits for approval before executing; the plan stays visible as a checklist and can be edited or scoped down while work runs. Whenever an agent needs to reach a new website, open a folder, or run code, the same approval card appears—allow it once, for this project, or always—and every decision can be reviewed or revoked from a single permissions screen. An OS-level sandbox with deny-by-default network egress sits underneath, and a human-approval broker gates code execution, network grants, host file access, deletions, MCP tools, remote compute, and skill persistence.
Built-in biosecurity safeguards
Biology is a dual-use domain, and Claude Science ships with safeguards specific to it: biosecurity rules are written unconditionally into every agent's system prompt, a per-turn bio trajectory classifier runs in the binary and cannot be disabled, and the product completed external red-teaming and Anthropic Safeguards review before public release. These sit on top of the runtime sandbox and approval broker as an additional layer for organizations whose risk and compliance teams will ask exactly this question.
Working with results
Scientists iterate on outputs in plain language. Click directly on a figure to drop an annotation, or just ask: drop the gridlines, make the axis log scale, switch to a colorblind-safe palette, or run it again without the outliers. The agent reads the exact code that produced the artifact and edits surgically rather than regenerating something that looks roughly right. Every version is saved with its provenance intact. From any point a scientist can fork the session to explore two approaches in parallel without losing the original thread.
Built-in scientific renderers display protein structures, DNA sequences, multiple sequence alignments, genome tracks, and small molecules natively, alongside spreadsheets, interactive HTML, PDFs, notebooks, and live LaTeX and Markdown for manuscript editing.
MCP connectors and extensions
Claude Science is MCP-native: any MCP server—data warehouses, ELNs, ticketing, and internal services—connects, and tools the rest of the organization already uses work here, too.
Scientific databases: Basecamp Research, Phylo, protocols.io, ToolUniverse, Open Targets, Wiley, Clarivate, Owkin
Lab and partner tools: Benchling, Modal, SandboxAQ, Revvity Signals, Boltz, Inductive Bio, Latch Bio, Synthesize Bio, Helix, 10x Genomics, Medidata, BioRender
When to use a skill vs. a connector
Use a connector when the answer lives in the organization's own systems, such as an ELN, a CTMS, or a regulatory document repository, and entitlements matter. Use a scientific data skill when the answer lives in the public record and the value is in querying it precisely, reproducibly, and in combination with other sources. Most real questions use both: Claude pulls the internal context through a connector, grounds it against public reference data through a skill, and returns an analysis the scientist can verify line by line.