3 min read

Foreword

3 min read
38 min remaining

Life sciences organizations are at a turning point in their AI adoption journeys, and researchers on the ground are the ones responsible for putting this new technology to work.

Deloitte's 2026 Life Sciences Outlook (opens in new tab), a survey of 280 biopharma and medtech leaders, found that 78% expect AI to play a central role in driving major change this year—yet only 14% report full implementation of AI tools into daily workflows, with another 40% still working toward it. Anthropic's own internal research, drawn from interviews with researchers across chemistry, physics, biology, and computational fields, found that 91% of scientists want more AI in their research, while 79% named trust and reliability as their number-one barrier to adoption.

A biologist's day spans literature, experiment design, data wrangling, analysis, figures, and writing, but the tools span PubMed, Jupyter, R, a cluster terminal, scientific data renderers, spreadsheets, and more. The labs and R&D orgs pulling ahead aren't the ones with the most compute or the biggest bioinformatics teams, they're the ones who've collapsed the distance between a scientist's question and a defensible result. Everyone else is still paying a toil tax on every experiment, and the gap only compounds.

Claude Science (opens in new tab) (in beta) is Anthropic's answer to this problem: an application for every digital step of life science, built to run next to the scientist's data and produce results that can be traced, reproduced, and defended. It sits inside a broader Claude product family—including Claude Chat, Claude Cowork, Claude Code, Claude for Microsoft 365, the Claude Platform, and Claude Managed Agents—that life sciences organizations like Novo Nordisk (opens in new tab), the Garvan Institute (opens in new tab), and Benchling (opens in new tab) use for the document, regulatory, and enterprise work that surrounds the science. This guide covers which surface to reach for when, then goes deep on deploying Claude Science inside a research organization, with customer examples and a rollout roadmap. Claude Science is intended for research use and is not designed for clinical or diagnostic decision-making. Items highlighted as being on Anthropic's roadmap are subject to change and do not represent a commitment.

Let's dive in.