Frequently asked questions for CIOs and IT leaders
Chapter 07Note: The questions below cover Claude Science primarily, with Claude.ai and Claude Cowork addressed where the answer differs. Custom applications built on the Claude Platform have additional configuration options handled directly with the account team.
Where does Claude Science run, and where does our data go?
Claude Science is a local application for macOS and Linux. It runs a daemon on the machine where you install it — a scientist's laptop, a lab Linux box, an HPC login node, or a cloud VM in your tenancy — with its UI in the browser. Files remain on the host and are read in place; content the agent reads as part of an analysis is sent to Anthropic's API as context, subject to your plan's data-use and retention commitments. An OS-level sandbox with deny-by-default network egress controls all other traffic leaving the host. Claude Science is not currently available through Amazon Bedrock, Google Vertex AI, or Microsoft Foundry.
What does Claude Science install on user endpoints?
A signed binary that runs as a user-space daemon plus a browser-based UI. No kernel-level components. On Linux it can run headless and be reached over an SSH tunnel from the scientist's laptop. Windows is not currently supported.
How is code execution and file access controlled?
A human-approval broker gates thirteen action kinds, including code execution, network grants, host file access, deletions, MCP tool calls, remote compute dispatch, and skill persistence. Every request surfaces as a single approval card—allow once, for this project, or always—and every decision can be reviewed or revoked from one permission screen. An OS-level sandbox with allowlist-proxy network egress, SSRF and DNS-rebind defenses, and seccomp hardening sits underneath. Plan mode is on by default, so the agent drafts a step-by-step plan and waits for approval before executing.
How does Claude Science reach our HPC cluster or GPU hosts?
From inside a session the agent can dispatch jobs to an SSH host, a SLURM cluster (batch directives are written automatically), or a serverless GPU account the user supplies. Dispatch targets are gated by the same approval broker, so Research IT can restrict which hosts a group's install is permitted to reach.
Can Claude Science be used with NIH controlled-access or patient-level data?
Claude Science installs next to the data so files do not have to leave the lab's machines, which is the design that makes it deployable in environments where uploading is not an option. That said, NIH controlled-access datasets (for example, dbGaP) typically require the analysis environment itself to meet NIST SP 800-171 controls, and Claude Science has not yet been assessed against that standard—formal NIH controlled-access data compliance is on the roadmap. Organizations working with controlled-access or patient-level data should pair the local-daemon model with their own data-governance review of the network allowlist and dispatch targets, and with internal policy on which datasets may be analyzed on which hosts. Claude Science is not a validated system; analyses that feed a regulated record go through the organization's existing qualified review.
Is Claude Science HIPAA-ready?
Not at launch. HIPAA readiness is on the post-launch roadmap. Until then, Claude Science should not be used to process protected health information. Your Anthropic account team can share current timing.
How is Claude Science priced, and how heavy is usage?
Claude Science draws down from the usage limits of the user's existing Claude plan (Pro, Max, Ultra, Team, or Enterprise), with no separate license and no free tier. It is token-intensive: scientists routinely run several long agentic analyses in parallel, and heavy users consume at a rate comparable to heavy Claude Code use, so organizations should plan usage limits accordingly and expect heavy individual users to need Max- or Ultra-tier limits. Users can monitor consumption from inside the application under Settings → Usage. A subsidized Team plan is available for academic and nonprofit research labs; contact your Anthropic account team or visit the life sciences solutions page for eligibility.
What biosecurity controls are in place?
Biosecurity rules ship unconditionally in every agent's system prompt, a per-turn bio trajectory classifier runs in the binary and cannot be disabled by the user or admin, and authentication is OAuth-only with no anonymous or API-key access against the product. Claude Science completed external red-teaming and Anthropic Safeguards review against CBRNE risk before public release. These bio-specific controls sit on top of the OS-level sandbox, deny-by-default network egress, and human-approval broker described above.
What retention controls are available?
Team and Enterprise plans support custom data retention. Claude Science is a stateful product—sessions, artifacts, and provenance bundles require storage to function — so Zero Data Retention does not apply. ZDR is available on the Claude Platform (API) and Claude Code for approved customers.
What identity and access controls do you support?
Team and Enterprise plans include SSO via SAML, SCIM for user provisioning, role-based access controls, and admin-managed plugin and skill marketplaces. Claude Science is governed from the same admin console: a Team admin enables it under capabilities settings, and an Enterprise admin scopes it to specific groups via a role with the Claude Science permission before enabling the capability.
How does Claude Science integrate with our ELN or internal services?
Claude Science is MCP-native. Any MCP server — Benchling, an internal LIMS, a data warehouse, a ticketing system — connects, and skills can wrap internal APIs so the lab's own tools become first-class. Connectors authenticate as the end user and respect entitlements at the project and folder level, so the agent only sees what the scientist already has access to.
Can Claude Science be used in GxP-regulated workflows?
Claude Science is not a validated system. Organizations typically deploy it in research, analysis, and draft-support roles, with a qualified scientist or reviewer approving every output before it enters a validated record, a regulatory submission, or a publication. The four-layer provenance on every artifact—description, code, conversation, and environment snapshot—gives the reviewer a complete record of how each result was produced. Pair the deployment with your own CSV/CSA assessment of the surrounding process; your Anthropic account team can share how other sponsors and research organizations have approached this.
Where are Claude.ai and Claude Cowork hosted?
Both are SaaS products hosted by Anthropic. Organizations that need workloads to run inside their own cloud perimeter typically build on the Claude Platform via Amazon Bedrock, Google Vertex AI, or Microsoft Foundry. Cowork is a signed desktop application for macOS and Windows that reads only the local folders the user explicitly grants access to.
Who are the subprocessors?
A current list of Anthropic subprocessors is published at trust.anthropic.com (opens in new tab) and updated as the list changes.
Learn more in our getting started guide (opens in new tab).
Resources
- Claude for life sciences solutions page (opens in new tab): how Claude helps research, clinical, regulatory, and medical affairs teams across the development lifecycle.
- Life sciences tutorials on Claude.com (opens in new tab): step-by-step guides covering literature review, single-cell analysis, protocol drafting, and connector setup.
- Claude skills catalog (opens in new tab): Anthropic's public catalog of community-contributed skills, useful for finding pre-built scientific skills before authoring your own.
- The Enterprise AI Guide for Life Sciences (opens in new tab): Anthropic's enterprise transformation guide for life sciences IT and digital leaders.